# Marketing Plugin

A marketing plugin primarily designed for [Cowork](https://claude.com/product/cowork), Anthropic's agentic desktop application — though it also works in Claude Code. Content creation, campaign planning, brand voice management, competitive analysis, and performance reporting.

## Installation

```bash
claude plugin marketplace add anthropics/knowledge-work-plugins
claude plugin install marketing@knowledge-work-plugins
```

## Commands

| Command | Description |
|---|---|
| `/draft-content` | Draft blog posts, social media, email newsletters, landing pages, press releases, and case studies |
| `/campaign-plan` | Generate a full campaign brief with objectives, channels, content calendar, and success metrics |
| `/brand-review` | Review content against your brand voice, style guide, and messaging pillars |
| `/competitive-brief` | Research competitors and generate a positioning and messaging comparison |
| `/performance-report` | Build a marketing performance report with key metrics, trends, and optimization recommendations |
| `/seo-audit` | Run a comprehensive SEO audit — keyword research, on-page analysis, content gaps, technical checks, and competitor comparison |
| `/email-sequence` | Design and draft multi-email sequences for nurture flows, onboarding, drip campaigns, and more |

## Skills

| Skill | Description |
|---|---|
| `content-creation` | Content type templates, writing best practices by channel, SEO fundamentals, headline formulas, and CTA guidance |
| `campaign-planning` | Campaign frameworks, channel selection, content calendar creation, budget allocation, and success metrics |
| `brand-voice` | Brand voice documentation, voice attributes, tone adaptation, style guide enforcement, and terminology management |
| `competitive-analysis` | Competitive research methodology, messaging comparison, content gap analysis, positioning, and battlecard creation |
| `performance-analytics` | Key metrics by channel, reporting templates, trend analysis, attribution modeling, and optimization frameworks |

## Example Workflows

### Drafting a Blog Post

```
> /draft-content
Type: blog post
Topic: How AI is transforming B2B marketing
Audience: Marketing directors at mid-market SaaS companies
Key messages: AI saves time on repetitive tasks, improves personalization, requires human oversight
Tone: Authoritative but approachable
Length: 1200 words
```

Claude will generate a structured blog post draft with an engaging headline, introduction with a hook, organized sections, SEO-optimized subheadings, and a clear call to action.

### Planning a Campaign

```
> /campaign-plan
Goal: Drive 500 signups for our new product launch
Audience: Technical decision-makers at enterprise companies
Timeline: 6 weeks
Budget range: $20,000-$30,000
```

Claude will produce a campaign brief covering objectives, audience segmentation, key messages, channel strategy, a week-by-week content calendar, and KPIs to track.

### Reviewing Content Against Brand Guidelines

```
> /brand-review
[paste your draft content]
```

If your brand style guide is configured in local settings, Claude will check your content against voice, tone, terminology, and messaging pillars. If not configured, Claude will ask about your guidelines or provide a generic review for clarity, consistency, and professionalism.

## Configuration

Configure your brand voice, style guide, and target personas in a local settings file for personalized output. This allows commands like `/draft-content` and `/brand-review` to automatically apply your brand standards without prompting each time.

## MCP Integrations

> If you see unfamiliar placeholders or need to check which tools are connected, see [CONNECTORS.md](CONNECTORS.md).

This plugin works with the following MCP servers:

- **Slack** — Share drafts, reports, and briefs with your team
- **Canva** — Create and edit design assets
- **Figma** — Access design files and brand assets
- **HubSpot** — Pull campaign data, manage contacts, and track marketing automation
- **Amplitude** — Pull product analytics and user behavior data for performance reporting
- **Notion** — Access briefs, style guides, and campaign documents
- **Ahrefs** — SEO keyword research, backlink analysis, and site audits
- **Similarweb** — Competitive traffic analysis and market benchmarking
- **Klaviyo** — Draft and review email marketing sequences and campaigns
- **Supermetrics** — Pull marketing data from multiple platforms for analytics and reporting
